# Practice-Area Intake Templates

Populated at cold-start from the professor's intake form(s). If none provided,
`/client-intake` uses the default question sets in `client-intake/SKILL.md` Step 2.

One file per practice area the clinic handles:

- `immigration.md` — status, entry, prior applications, country conditions, family, criminal history, timeline
- `housing.md` — housing type, what happened, lease/payment, habitability, timeline
- `family.md` — relationship, children, safety, existing orders, timeline
- `consumer.md` — debt type, who's contacting, documentation, filed against, timeline

Each template: the questions to ask, in the order to ask them, with notes on
sensitive handling (e.g., criminal history in immigration — explain why asking).
