---
name: form-generation
description: >
  Reference: DEPRECATED — use `/draft` instead. This skill has been folded into
  the draft skill, which handles practice-area document generation including
  form population. Kept as a redirect for migration.
user-invocable: false
---

# [DEPRECATED] Form Generation → see `/draft`

This skill was folded into `skills/draft/` during the v2 rebuild. The `/draft`
command handles first-draft generation for all clinic documents including form
population (asylum applications, eviction answers, protective order petitions,
etc.) with practice-area templates and jurisdiction-aware formatting.

**Use `/draft [document type]` instead.**

See `skills/draft/SKILL.md` for the full workflow.
