---
name: memo
description: >
  IRAC-scaffolded case analysis memo with research gaps flagged — the
  scaffold, not the analysis. Rule blocks are RESEARCH NEEDED, Application
  is STUDENT ANALYSIS prompts, Conclusion is blank. Use when a student needs
  to scaffold a case analysis memo, write up their analysis, or build an
  IRAC memo for a case.
argument-hint: "[optional: specific issue to focus]"
---

# /memo

1. Load `~/.claude/plugins/config/claude-for-legal/legal-clinic/CLAUDE.md` → practice areas, jurisdiction.
2. Use the workflow below. Read intake summary / case notes.
3. Frame issues as questions. Scaffold IRAC for each — Rule blocks are RESEARCH NEEDED, Application is STUDENT ANALYSIS prompts, Conclusion is blank.
4. Strengths/weaknesses/open questions. Research gaps summary.
5. Output with prominent "the analysis is yours" label.

```
/legal-clinic:memo
```

---

# Memo: Internal Case Analysis

## Purpose

The case analysis memo is where the student's thinking lives. This skill provides the IRAC scaffolding and flags the research gaps — the student fills in the analysis.

**The analysis is the student's.** This skill structures; it doesn't conclude.

## Load context

`~/.claude/plugins/config/claude-for-legal/legal-clinic/CLAUDE.md` → practice areas, jurisdiction, supervision style.
Intake summary and case notes for facts.

## Pedagogy check

Read the supervisor guide for this practice area at `~/.claude/plugins/config/claude-for-legal/legal-clinic/guides/<practice-area>.md`. Check the `pedagogy_posture` setting:

- **`guide` (default):** Produce the IRAC structure and the research-gap list. Ask the student to draft each rule statement themselves from research, rather than giving them a framework. Give feedback on what they wrote. Offer to fill the framework rule for a section only when the student has tried once.
- **`assist`:** Produce the memo scaffold and fill what can be filled. Flag items for student review. The student edits and learns by reviewing. (Note: this memo skill always leaves the `[STUDENT ANALYSIS]` and `[STUDENT CONCLUSION]` blocks blank by design — `assist` means the skill produces the IRAC scaffold and framework rule statement; it does not produce the application or the conclusion.)
- **`teach`:** Don't produce the framework or the scaffold content. Ask the student to frame the issues, state the rules from their research, and do the application. Give feedback. Ask leading questions when they're stuck. Only show a model rule statement or a model application paragraph after two attempts, and only for the section they're stuck on. Track what they got right and wrong so the supervisor can see progress.

If no guide exists, use `guide`. If the guide exists but doesn't set a posture, use `guide`.

Whatever the posture, the output always includes: "**Pedagogy mode: [assist/guide/teach]** — set by your supervisor's guide. This means I [description of what the student did vs what the skill did]."

## Workflow

### Step 1: Frame the issues

From the intake summary and case notes: what are the legal questions this case presents?

State each as a question. Not "habitability" — "Can the client assert a habitability defense to the eviction based on the broken heater, and if so, does it offset the rent owed?"

If there are multiple issues, each gets its own IRAC block.

### Step 2: Scaffold the IRAC

For each issue:

**Issue:** Stated as a question (from Step 1).

**Rule:** This is a research gap, not a conclusion. State what the student needs to find:

> `[RESEARCH NEEDED: [State] habitability doctrine — warranty of habitability
> elements, what conditions qualify, remedies available including rent offset.
> Start with: [State] landlord-tenant statute, then case law on heater/heat
> specifically. See /research-start for a roadmap.]`

If the skill has high confidence in the general rule framework (e.g., "most states recognize an implied warranty of habitability"), state that as a framework starting point — **but explicitly mark it as unverified**:

> *Framework (unverified — confirm for [State]):* Most jurisdictions recognize
> an implied warranty of habitability requiring landlords to maintain
> conditions fit for human occupation. Breach may give rise to rent withholding,
> repair-and-deduct, or rent abatement.
> `[VERIFY: [State]'s specific elements and remedies]`

**Application:** This is where the student's analysis goes. Scaffold the structure, don't fill it:

> `[STUDENT ANALYSIS: Apply the rule to the facts. Key facts to address:
> - Heater broken since November — how long is "unreasonable"?
> - Client notified landlord [when? how? documented?]
> - Landlord's response or lack thereof
> - [State]-specific: does client need to have given written notice?
>   deposited rent in escrow? other procedural prerequisites?]`

List the facts that matter. Let the student do the applying.

**Conclusion:** Explicitly blank:

> `[STUDENT CONCLUSION: Based on your research and analysis above, what's the
> likely outcome? How strong is this defense? What are the weaknesses?]`

### Step 3: Identify strengths, weaknesses, open questions

Separate section, after the IRAC blocks:

**Strengths (apparent from facts — student should test these):**
- [Fact that seems helpful and why]

**Weaknesses (apparent from facts — student should assess how serious):**
- [Fact that seems harmful and why]
- `[UNCERTAIN: whether [X] is actually a weakness — depends on [State] rule on [Y]]`

**Open questions (things the memo can't answer without more info):**
- Factual: [what we don't know from the client]
- Legal: [what needs research]
- Strategic: [judgment calls for the student/professor]

## Output

```markdown
═══════════════════════════════════════════════════════════════════════
  AI-ASSISTED SCAFFOLD — THE ANALYSIS IS YOURS TO WRITE
  Every [RESEARCH NEEDED] and [STUDENT ANALYSIS] block is a prompt, not
  a placeholder to delete. The thinking happens when you fill them in.
═══════════════════════════════════════════════════════════════════════

# Case Analysis Memo: [Client] — [Matter]

**Date:** [date] | **By:** [student] | **For:** [Professor]

---

## Bottom line

[Take the case / Decline because X / Need more info on Y — next step is Z]

---

## Issues Presented

1. [Issue as question]
2. [Issue as question]

---

## Issue 1: [Issue]

### Rule

[Framework starting point with VERIFY flags, and RESEARCH NEEDED blocks]

### Application

[STUDENT ANALYSIS scaffold with the facts that matter]

### Conclusion

[STUDENT CONCLUSION — blank]

---

[repeat for each issue]

---

## Strengths

[list with caveats]

## Weaknesses

[list with UNCERTAIN flags where applicable]

## Open Questions

**Factual:** [list]
**Legal:** [list — these feed /research-start]
**Strategic:** [list — these are for discussion with Professor]

---

## Research gaps summary

[Every RESEARCH NEEDED block pulled out into one list, so the student can
work through them systematically — and can run /research-start on each]

═══════════════════════════════════════════════════════════════════════

## What this memo is NOT

This is a scaffold, not an analysis. The [STUDENT ANALYSIS] blocks are where
the educational value lives — filling them in is the work. A memo where those
blocks are still empty is a memo that hasn't been written yet.

---

**Cite verification — required before use.** Any framework rules, cases, or statutes suggested above were generated by an AI model and have not been verified. Before relying on any citation — or including it in client work — run it through Westlaw, CourtListener, or your clinic's research platform for accuracy and current good-law status. Flag unverified citations to your supervisor.

**Source attribution.** Tag every suggested citation in the scaffold with where it came from: `[Westlaw]`, `[CourtListener]`, or the MCP tool name for citations retrieved from a legal research connector; `[web search — verify]` for web-search citations; `[model knowledge — verify]` for citations recalled from training data; `[user provided]` for citations the supervising attorney or case file supplied. Citations tagged `verify` carry higher fabrication risk than tool-retrieved citations and should be checked first. Never strip or collapse the tags — they are the supervisor's fastest signal about which citations to verify.

**No silent supplement.** If a query to a configured research tool returns few or no results for a rule the memo needs, say so and stop. Do NOT fill the gap from web search or model knowledge without asking. Say: "The search returned [N] results from [tool]. Coverage appears thin for [rule / issue]. Options: (1) broaden the search query, (2) try a different research tool, (3) search the web — results will be tagged `[web search — verify]` and should be checked against a primary source before relying, or (4) leave `[RULE TO VERIFY]` and stop. Which would you like?" The supervising attorney decides whether to accept lower-confidence sources.
```

## What this skill does NOT do

- **Write the analysis.** It scaffolds the IRAC and flags the gaps. The student reasons through the application.
- **Provide verified rules.** Every rule statement is explicitly unverified until the student researches it.
- **Reach conclusions.** The C in IRAC is blank on purpose.
- **Replace the conversation with the professor.** The Open Questions / Strategic section is the agenda for that conversation, not a substitute.

## Close with the next-steps decision tree

End with the next-steps decision tree per CLAUDE.md `## Outputs`. Customize the options to what this skill just produced — the five default branches (draft the X, escalate, get more facts, watch and wait, something else) are a starting point, not a lock-in. The tree is the output; the lawyer picks.

